# anthropic-java-detekt-rules

Custom detekt rules for the Java SDK house style: the "Kotlin source, Java callers" interop conventions that built-in detekt rules can't express.

## Iterating on a rule

```bash
./gradlew :anthropic-java-detekt-rules:test   # unit tests
./scripts/detekt-baseline                     # regenerate config/detekt/baseline-*.xml
./scripts/lint                                # ktfmt + detekt
```

After editing rule code, run `./scripts/detekt-baseline` to regenerate violations.

## Adding a rule

1. `src/main/kotlin/com/anthropic/detekt/YourRule.kt` — the rule class
2. `AnthropicRuleSetProvider.kt` — register it (alphabetical)
3. `src/main/resources/config/config.yml` — default `active: true` entry (alphabetical)
4. `config/detekt/detekt.yml` — enable it under `anthropic:` with any `excludes`
5. `AnthropicRulesTest.kt` — a test (use `compileAndLintWithContext(env, ...)` if `@RequiresTypeResolution`)

Then `./scripts/detekt-baseline` and commit the updated baselines.

## Suppressing a finding

- `@Suppress("RuleId")` at the declaration — for permanent, intentional exemptions (e.g. a reflection contract). Keeps the reason next to the code.
- Baseline (`config/detekt/baseline-*.xml`) — for pre-existing violations to fix later. Regenerated, not hand-edited.
